# Slack × Claude Managed Agents bridge

Stateless webhook bridge: Slack `app_mention` → Managed Agents session (with routing metadata) → `session.status_idled` webhook → `chat.postMessage` in-thread.

## When the user asks to set this up, get it working, or debug it

1. **Invoke `/claude-api` first.** That skill loads the full Managed Agents API reference (agents, sessions, environments, events, webhooks, outcomes, multiagent, vaults, memory stores). Use it as the source of truth for any SDK call you write or edit. Don't guess field names.
2. **Read `./skill.md`** and walk the user through it step by step. It has the ordered checklist, every gotcha (scope vs event-subscription, `xoxb` vs `xapp`, workspace-scoped webhooks, retrieve-then-filter), and the debugging table.
3. **After the base bridge works, offer extensions.** Ask the user which (if any) they want, then edit `agents/slack-assistant.md` and run a bare `ant apply --yes`, which publishes the edit as a new agent version, and/or edit `src/agent.ts` for the session side. A new resource is one more file (`memory_stores/<name>.yaml`, `vaults/<name>.yaml`, another `agents/<name>.md`) that `ant apply --yes agents environments memory_stores vaults` (name whichever directories exist) creates and records in `claude-lock.json`; read its ID in `src/resources.ts` the way the agent's is read.
   - **GitHub repo**: mount a repo into the session container (`resources: [{type: "github_repository", ...}]` on `sessions.create`)
   - **MCP tools**: e.g. Slack or GitHub MCP so the agent can act, not only reply (`mcp_servers` + `mcp_toolset` in `agents/slack-assistant.md`, a `vaults/<name>.yaml` for the credential, which `ant apply` manages from ant 1.34, then `vault_ids` on the session)
   - **Outcomes**: rubric-graded iterate loop (`user.define_outcome` event instead of `user.message`)
   - **Multiagent**: coordinator + subagent roster (`multiagent: {type: coordinator, agents: [./<other>.md]}` in `agents/slack-assistant.md`; `ant apply` resolves the path and pins the version)
   - **Memory store**: cross-session persistence (add `memory_stores/<name>.yaml`, apply it, then `resources: [{type: "memory_store", ...}]` on `sessions.create` with the store's ID from `claude-lock.json`)
   - **Custom tools**: host-side execution via `agent.custom_tool_use` / `user.custom_tool_result`

   Pull exact shapes from the `/claude-api` skill's `shared/managed-agents-*.md` docs.

Run the server with `bun run dev`. Agent provisioning is `ant apply --yes agents environments` from this directory (ant 2.0 or later; name the directories rather than `.`, and pass `--yes` because you have no terminal for its confirmation prompt, or `--dry-run` to show the plan first): it creates the agent and environment from `agents/slack-assistant.md` and `environments/slack-assistant.yaml`, records their IDs in `claude-lock.json`, which `src/resources.ts` reads, and on re-runs pushes file edits onto the same resources. It needs `ant auth login` or an exported `ANTHROPIC_API_KEY`; it does not read `.env`. If it prints `refusing to apply`, a resource was changed or archived in the Console: show the user the reason before reaching for `--force`.
