# Slack × Claude Managed Agents

`@mention` a Claude [Managed Agent](https://platform.claude.com/docs/en/managed-agents/overview) in Slack and get the reply in-thread. The bridge is stateless: the session's `metadata` (`slack_channel`, `slack_thread_ts`) is the only routing state, so there is no database and no mapping table.

```
Slack @mention ──▶ /slack/events ──▶ sessions.create (+ metadata) ──▶ 204
                                                  │
                                Claude runs to idle on Anthropic infra
                                                  │
/managed-agents/webhook ◀── session.status_idled ◀┘
      │
      └──▶ sessions.retrieve → read metadata → chat.postMessage
```

## Quickstart

Needs [Bun](https://bun.sh/), the [`ant` CLI](https://platform.claude.com/docs/en/cli-sdks-libraries/cli/quickstart) 2.0 or later (`brew install anthropics/tap/ant`), a public HTTPS tunnel such as ngrok, and Anthropic auth: `ant auth login` once, or an API key from [platform.claude.com](https://platform.claude.com/).

```bash
cd managed-agents/slack
bun install
claude "walk me through setting this up"   # reads skill.md and drives the rest
```

Claude walks through the Slack app, the agent and webhook, the env vars, and `bun run dev` in the order that works. The order matters: Slack verifies the Request URL the moment you save it, so the server has to be up first.

Or by hand:

```bash
ant auth login                  # or export ANTHROPIC_API_KEY
ant apply agents environments   # creates the agent + environment, records their IDs in claude-lock.json
cp .env.example .env            # then follow the local dev checklist in skill.md for the Slack and webhook halves
bun run dev
```

[`ant apply`](https://platform.claude.com/docs/en/cli-sdks-libraries/cli/apply) reads the agent from [`agents/slack-assistant.md`](agents/slack-assistant.md), whose frontmatter is the configuration and whose prose is the system prompt, and the environment from [`environments/slack-assistant.yaml`](environments/slack-assistant.yaml). It shows the plan and creates both once you approve, and the bridge reads their IDs from the `claude-lock.json` it writes. To change the agent (model, prompt, tools), edit its file and run a bare `ant apply`, which reconciles every file the lockfile tracks and publishes a new version of the same agent. This repository ignores `claude-lock.json`, since every reader creates their own resources. In a project of your own, commit it.

## Files

| | |
|---|---|
| `agents/slack-assistant.md`, `environments/slack-assistant.yaml` | The agent and its environment, as files for `ant apply` |
| `src/resources.ts` | Reads the agent and environment IDs from `claude-lock.json`, falling back to `CLAUDE_*_ID` where it has no entry |
| `src/main.ts` | Bun server, routes |
| `src/slack-events.ts` | Verify Slack sig, `url_verification`, fire-and-forget kickoff |
| `src/agent.ts` | `sessions.create` + `user.message` with routing metadata |
| `src/managed-agents-webhook.ts` | `beta.webhooks.unwrap` → filter by metadata → `chat.postMessage` |
| `skill.md` | Mental model, gotchas, setup checklist, debugging |

Requires `@anthropic-ai/sdk` ≥ 1.0.0.
