# Setup tips & tricks: Slack × Claude Managed Agents webhook bridge

Things that aren't obvious from the docs and tend to cost debugging time.

---

## Mental model

### Two webhooks, one bridge

- **Slack → bridge** (`/slack/events`) fires on @mention. Payload carries `channel`, `ts`, `thread_ts`, `user`, `text`.
- **Anthropic → bridge** (`/managed-agents/webhook`) fires on session idle. Payload carries **only** the session ID.

Neither carries the agent's output. Both are *signals* with IDs.

### The webhook is a doorbell, not a delivery

Anthropic's `session.status_idled` payload is deliberately thin: `{type, id}`. You follow up with `sessions.retrieve(id)` (metadata) and `sessions.events.list(id)` (output). Push the signal, pull the data.

### `metadata` is the entire routing state

On kickoff, set `metadata: {slack_channel, slack_thread_ts, slack_team}`. When the idle webhook arrives later with only a session ID, retrieve the session, read those keys back, and `chat.postMessage` to exactly the right thread, with nothing stored in the bridge itself. This is what makes it stateless.

### Slack's 3-second ack window

Slack retries any event that doesn't get a 2xx within 3 seconds. The bridge **must** return before the session finishes. So: verify the signature, dedupe on `event_id`, fire `kickoffAgentSession()` without awaiting it, and return 204 immediately.

---

## Gotchas

### Use a developer sandbox, not your company workspace

Slack's [Developer Program sandboxes](https://api.slack.com/developer-program/sandboxes) give you a free Enterprise Grid org to test in: admin rights, fake users/channels, no risk of installing a half-built bot into production. This is **not** the "agent quickstart". It's **Developer Program → Sandboxes**:

1. Join the [Slack Developer Program](https://api.slack.com/developer-program) → activate via email → accept ToS.
2. From the program dashboard: **Provision Sandbox** → pick empty or pre-loaded with fake users/channels → click again.
3. Finish setup from the email invite. You become Primary Org Owner. Name the org and create at least one workspace inside it.
4. Create your app against that sandbox workspace and develop normally.

### OAuth scope ≠ event subscription

Adding `app_mentions:read` under **OAuth & Permissions → Bot Token Scopes** grants *permission* to see mentions. It does **not** cause Slack to deliver them. You must *also* go to **Event Subscriptions**, toggle it **On**, set the Request URL, and add `app_mention` under "Subscribe to bot events." Two separate pages. Miss the second one and you get zero deliveries with no error anywhere.

### `xoxb-` vs `xapp-`: two tokens, two pages, easy to grab the wrong one

| Token | Prefix | Page | Used for |
|---|---|---|---|
| Bot User OAuth Token | `xoxb-` | OAuth & Permissions (after install) | `chat.postMessage`. **This is the one you want** |
| App-Level Token | `xapp-` | Basic Information → App-Level Tokens | Socket Mode WebSocket only |

`chat.postMessage` with an `xapp-` token fails with `invalid_auth`. The `xoxb-` token only exists after you've added at least one bot scope **and** clicked Install/Reinstall to Workspace.

### Bridge must be running before you save the Request URL

Saving the Event Subscriptions URL triggers an immediate `url_verification` POST. If nothing is listening on the tunnel you get "Your URL didn't respond" and the URL won't save. Start `bun run dev` first, *then* paste the URL.

### Anthropic webhooks are workspace-scoped

The endpoint you register in Console only receives events for sessions **in that same workspace**. If your Anthropic credentials are from workspace A but you registered the endpoint in workspace B: zero deliveries, silently. Match the workspace picker on the Webhooks page to the Workspace column on your API key, or to the workspace `ant auth login` signed you into.

### A workspace webhook fires for *every* session in the workspace

Not only yours. If the Anthropic workspace is shared with other agents, scripts, or teammates, **every** `session.status_idled` in that workspace hits your endpoint. Your handler has to filter:

- **Retrieve-then-filter, always first.** `sessions.retrieve(id)` → check for your `slack_channel` metadata key → bail with 204 if absent. Do this *before* `events.list()` or any other work. Otherwise unrelated sessions throw 404 deeper in the handler.
- **Catch 404/403 on `sessions.retrieve`.** Sessions created under other API keys in the same workspace aren't readable by yours.
- **For production, use a dedicated Anthropic workspace.** Each unrelated session costs one `retrieve()` call to discard it. A workspace that only contains this agent's sessions avoids that.

### The idle webhook only trusts routes it signed

`metadata` says where to reply, but it does not prove the session is the bridge's. Anyone with credentials for the same Anthropic workspace can start a session, on this same agent, with `slack_channel` and `slack_thread_ts` of their choosing. A handler that trusted those keys would post their text into your Slack channel with your bot token. Checking `session.agent.id` and `session.environment_id` is a useful first filter and nothing more, because agent IDs are not secrets.

So at kickoff `src/agent.ts` stores `slack_route_sig`, an HMAC over the session ID, channel, and thread, keyed by a secret derived from `SLACK_SIGNING_SECRET`, which never leaves the bridge. `src/managed-agents-webhook.ts` recomputes it and compares in constant time before posting anything. The session ID is part of the signed text on purpose: metadata is readable by the same people who can forge it, so a signature over the route alone could be copied onto another session. The signature is also single-use. A signed session is still a session that anyone with workspace credentials can send another message to, and its next idle would post their text into the channel. So once the bridge has delivered, or decided it never will, it deletes `slack_route_sig` from the metadata, and later idles are refused. A retryable failure leaves it in place so the retry can still verify. The bridge also remembers delivered sessions in memory and takes a per-session lock right after verifying, because the remote delete can fail and two idle events for one session carry different event ids. And the signed text includes an issued-at time: a route older than 24 hours is refused, so one whose delivery keeps failing does not stay live with no end. An agent run longer than that loses its reply. Raise `MAX_AGE_SECONDS` in `src/route-signature.ts` if yours do. If you fork this, keep the verify call between the metadata read and the first Slack call, and keep the delete after the delivery. Rotating `SLACK_SIGNING_SECRET` invalidates the signatures of sessions still running, and their replies are dropped with a log line.

### Message text is untrusted input

The prompt is whatever a Slack user typed. The agent has the full toolset (`bash`, web fetch) with `always_allow`, in a sandbox with unrestricted egress, and nobody approves a step. `src/agent.ts` wraps the message in `<slack_message>` tags and the system prompt tells the agent that tagged text is data. That lowers the odds that an injected instruction is followed. It does not remove them. Keep secrets out of the sandbox, scope any repo or MCP credentials you add to what a hostile message should be able to touch, and consider switching `environments/slack-assistant.yaml` to `limited` networking with an allowlist.

### `unwrap()` needs a plain header map

`client.beta.webhooks.unwrap(body, {headers})` wants `Record<string, string>`, not a fetch `Headers` object. Pass `Object.fromEntries(req.headers)`.

### `event.id` is your idempotency key

Anthropic retries failed deliveries with the **same** top-level `event.id`. Slack retries with the same `event_id` inside the body. Dedupe on both, but only mark an Anthropic id handled once handling finished. If it threw, the retry has to be processed or the reply is lost. A duplicate that arrives while the first attempt is still running gets a 503, not a 204: acking it would mark the event delivered while the outcome is still unknown. Return 2xx once you've either handled or ignored the event. Anything else triggers a retry, and ~20 consecutive Anthropic failures auto-disables your endpoint.

### No approval surface, so tools are `always_allow`

`agents/slack-assistant.md` sets `permission_policy: {type: always_allow}` on the toolset. An `always_ask` tool idles the session with `stop_reason: requires_action`. The bridge reads the idle event's `stop_reason`, so it posts a warning that the agent is waiting on an approval nobody can give, not the half-finished preamble. `budget_reached`, `refusal` and `retries_exhausted` get a warning too. Only `end_turn` posts the reply. If you add an approval flow (a Slack button that sends `user.tool_confirmation`), switch the risky tools back to `always_ask`.

---

## Local dev checklist

1. `ngrok http 3000` → note the public URL. Optionally set it as `BASE_URL` in `.env` so the startup log prints the two full webhook URLs.
2. `ant auth login` (or export `ANTHROPIC_API_KEY`), then `ant apply agents environments`. It creates the agent and environment and writes their IDs to `claude-lock.json`, which the bridge reads at startup. Nothing to paste into `.env` for them; `cp .env.example .env` for the Slack secrets below.
3. Slack app → **OAuth & Permissions** → Bot Token Scopes: `app_mentions:read`, `chat:write` (+ `im:history` for DMs) → **Install to Workspace** → copy `xoxb-…` → `SLACK_BOT_TOKEN`.
4. Slack app → **Basic Information** → copy **Signing Secret** → `SLACK_SIGNING_SECRET`.
5. Claude Console → **Manage → Webhooks**: `<url>/managed-agents/webhook`, subscribe `session.status_idled` + `session.status_terminated` → copy `whsec_…` → `ANTHROPIC_WEBHOOK_SIGNING_KEY`. **Same workspace as your Anthropic credentials.**
6. `bun run dev`. The server must be up *before* step 7.
7. Slack app → **Event Subscriptions** → On → Request URL `<url>/slack/events` → Verified ✓ → add bot event `app_mention` (+ `message.im` for DMs, and turn on **App Home → Messages Tab**) → **Save Changes** → reinstall if prompted.
8. In Slack: `/invite @your-bot` to a channel, then `@your-bot hello`.

### Debugging a silent failure

- **Nothing in the bridge log at all** → Slack isn't reaching you. Check `curl localhost:4040/api/requests/http` (ngrok's request log). No `/slack/events` POSTs = Event Subscriptions not saved, or Socket Mode is on.
- **`[agent] kickoff` logged but no reply** → ngrok log shows `/managed-agents/webhook` POSTs? If none: Anthropic workspace mismatch or endpoint not saved. If 401: `ANTHROPIC_WEBHOOK_SIGNING_KEY` mismatch. If the log shows `chat.postMessage failed`: `invalid_auth` means `SLACK_BOT_TOKEN` is wrong (check for `xapp-`), `missing_scope` means no `chat:write`.
- **`FATAL: no agent or environment ID`** → `ant apply agents environments` hasn't run in this directory yet, so there is no `claude-lock.json` beside `package.json`, or it stopped partway and the lockfile lacks one of the two (run it again and read its error). If you ran it from another directory, the lockfile is there instead: run it again from here.
- **`ant apply` fails with 409 on the environment** → environment names are unique per workspace and someone already created `quickstart-slack-assistant-env` there (an earlier run of this quickstart's old `agents/setup.sh`, usually). The environment is created first, so the agent was not created either. `ant apply` can't adopt an existing resource: change `name` in `environments/slack-assistant.yaml` and run `ant apply agents environments` again. To reuse the existing environment instead, delete `environments/slack-assistant.yaml`, set its ID as `CLAUDE_ENVIRONMENT_ID` in `.env`, and run `ant apply agents`.
- **The bot answers with an old prompt or model** → check the `Using agent ... (from ...)` line the bridge prints at startup. `from CLAUDE_AGENT_ID` means there is no `claude-lock.json` entry and an ID from `.env` or `.env.local` is in use (Bun loads both, and an older setup of this bridge wrote IDs there): run `ant apply agents environments` here, or delete the stale lines.
- **`chat.postMessage failed ... not_in_channel`** → `/invite @your-bot` to the channel first.

---

## Production notes

- Replace ngrok with a real deploy. Nothing else changes.
- Replace the in-memory `seenEventIds` Sets with Redis/DB for multi-instance idempotency.
- For a distributed (multi-workspace) Slack app, swap the static `SLACK_BOT_TOKEN` for a per-team store keyed on `metadata.slack_team`, and add the Slack OAuth flow.
- Each @mention starts a fresh session (no memory across turns). For threaded conversations, cache `thread_ts → session_id` and send follow-ups via `sessions.events.send` instead of `sessions.create`.
